---
name: template-skill
description: Replace with description of the skill and when Claude should use it.
---

# Insert instructions below
